# Architecture
Source: https://modelcontextprotocol.io/specification/2026-07-28/architecture/index

The Model Context Protocol (MCP) follows a client-host-server architecture where each
host can run multiple client instances. MCP is a stateless protocol: every request is
self-contained and carries its own protocol version and capabilities.
This architecture enables users to integrate AI capabilities across applications while
maintaining clear security boundaries and isolating concerns. Built on JSON-RPC, MCP
provides a protocol focused on context exchange between clients and servers.

## Core Components

```mermaid theme={null}
graph LR
    subgraph "Application Host Process"
        H[Host]
        C1[Client 1]
        C2[Client 2]
        C3[Client 3]
        H --> C1
        H --> C2
        H --> C3
    end

    subgraph "Local machine"
        S1[Server 1<br>Files & Git]
        S2[Server 2<br>Database]
        R1[("Local<br>Resource A")]
        R2[("Local<br>Resource B")]

        C1 --> S1
        C2 --> S2
        S1 <--> R1
        S2 <--> R2
    end

    subgraph "Internet"
        S3[Server 3<br>External APIs]
        R3[("Remote<br>Resource C")]

        C3 --> S3
        S3 <--> R3
    end
```

### Host

The host process acts as the container and coordinator:

* Creates and manages multiple client instances
* Controls client connection permissions and lifecycle
* Enforces security policies and consent requirements
* Handles user authorization decisions
* Coordinates AI/LLM integration
* Manages context aggregation across clients

### Clients

Each client is created by the host and communicates with exactly one server:

* Communicates with exactly one server
* Attaches protocol version and capabilities to every request
* Routes protocol messages bidirectionally
* Manages subscriptions and notifications
* Maintains security boundaries between servers

A host application creates and manages multiple clients, with each client having a 1:1
relationship with a particular server.

### Servers

Servers provide specialized context and capabilities:

* Expose resources, tools and prompts via MCP primitives
* Operate independently with focused responsibilities
* Request client input (e.g. elicitation[^deprecated-input]) via `InputRequiredResult` within a reply
* Must respect security constraints
* Can be local processes or remote services

[^deprecated-input]: Sampling and roots requests are also delivered via `InputRequiredResult`, but both are deprecated as of protocol version `2026-07-28` and should not be used in new implementations. See [Deprecated Features](/specification/2026-07-28/deprecated).

## Design Principles

MCP is built on several key design principles that inform its architecture and
implementation:

1. **Servers should be extremely easy to build**
   * Host applications handle complex orchestration responsibilities
   * Servers focus on specific, well-defined capabilities
   * Simple interfaces minimize implementation overhead
   * Clear separation enables maintainable code

2. **Servers should be highly composable**
   * Each server provides focused functionality in isolation
   * Multiple servers can be combined seamlessly
   * Shared protocol enables interoperability
   * Modular design supports extensibility

3. **Servers should not be able to read the whole conversation, nor "see into" other
   servers**
   * Servers receive only necessary contextual information
   * Full conversation history stays with the host
   * Each server maintains isolation
   * Cross-server interactions are controlled by the host
   * Host process enforces security boundaries

4. **Features can be added to servers and clients progressively**
   * Core protocol provides minimal required functionality
   * Additional capabilities can be negotiated as needed
   * Servers and clients evolve independently
   * Protocol designed for future extensibility
   * Backwards compatibility is maintained

## Capability Negotiation

The Model Context Protocol uses a capability-based negotiation system where clients and
servers declare their supported features. Clients include their
capabilities in `_meta.io.modelcontextprotocol/clientCapabilities` on every request.
Servers advertise their capabilities in response to
[`server/discover`](/specification/2026-07-28/server/discover), which clients may call before
any other request for up-front capability discovery.

* Servers declare capabilities like tool support, resource subscriptions, and prompt
  templates
* Clients declare capabilities like elicitation handling
* Both parties must respect declared capabilities throughout the interaction
* Additional capabilities can be negotiated through extensions to the protocol

```mermaid theme={null}
sequenceDiagram
    participant Host
    participant Client
    participant Server

    opt Discovery
        Client->>Server: server/discover
        Server-->>Client: supported versions + capabilities
    end

    loop Client Requests
        Host->>Client: User- or model-initiated action
        Client->>Server: Request (with _meta: version, clientCapabilities)
        alt Server requires client input
            Server-->>Client: InputRequiredResult (e.g. elicitation/create)
            Client->>Host: Ask user for input
            Host-->>Client: User response
            Client->>Server: Original request (with input)
        end
        Server-->>Client: Response
        Client-->>Host: Update UI or respond to model
    end

    opt Subscriptions
        Client->>Server: subscriptions/listen (toolsListChanged, resourceSubscriptions, …)
        Server--)Client: notifications/subscriptions/acknowledged
        loop Stream
            Server--)Client: notifications/* (tagged with subscriptionId)
        end
    end
```

Each capability unlocks specific protocol features on a per-request basis. For example:

* Implemented [server features](/specification/2026-07-28/server) must be advertised in the
  server's capabilities
* Receiving resource update notifications requires opening a
  [`subscriptions/listen`](/specification/2026-07-28/basic/patterns/subscriptions) stream
  with the desired resource URIs
* [Tool](/specification/2026-07-28/server/tools) invocation requires the server to declare tool capabilities

This capability negotiation ensures clients and servers have a clear understanding of
supported functionality while maintaining protocol extensibility.